---
allowed-tools: Bash(git checkout --branch:*), Bash(git add:*), Bash(git status:*), Bash(git push:*), Bash(git commit:*), Bash(gh pr create:*)
description: Commit, push, and open a PR
---

## Context

- Current git status: !`git status`
- Current git diff (staged and unstaged changes): !`git diff HEAD`
- Current branch: !`git branch --show-current`

## Your task

Based on the above changes:
1. Create a new branch if on main
2. Create a single commit with an appropriate message
3. Push the branch to origin
4. Create a pull request using `gh pr create`
5. You have the capability to call multiple tools in a single response. You MUST do all of the above in a single message. Do not use any other tools or do anything else. Do not send any other text or messages besides these tool calls.
