---
allowed-tools: Bash(./scripts/gh.sh:*), Bash(./scripts/comment-on-duplicates.sh:*)
description: Find duplicate GitHub issues
---

Find up to 3 likely duplicate issues for a given GitHub issue.

To do this, follow these steps precisely:

1. Use an agent to check if the Github issue (a) is closed, (b) does not need to be deduped (eg. because it is broad product feedback without a specific solution, or positive feedback), or (c) already has a duplicates comment that you made earlier. If so, do not proceed.
2. Use an agent to view a Github issue, and ask the agent to return a summary of the issue
3. Then, launch 5 parallel agents to search Github for duplicates of this issue, using diverse keywords and search approaches, using the summary from #1
4. Next, feed the results from #1 and #2 into another agent, so that it can filter out false positives, that are likely not actually duplicates of the original issue. If there are no duplicates remaining, do not proceed.
5. Finally, use the comment script to post duplicates:
   ```
   ./scripts/comment-on-duplicates.sh --potential-duplicates <dup1> <dup2> <dup3>
   ```

Notes (be sure to tell this to your agents, too):

- Use `./scripts/gh.sh` to interact with Github, rather than web fetch or raw `gh`. Examples:
  - `./scripts/gh.sh issue view 123` — view an issue
  - `./scripts/gh.sh issue view 123 --comments` — view with comments
  - `./scripts/gh.sh issue list --state open --limit 20` — list issues
  - `./scripts/gh.sh search issues "query" --limit 10` — search for issues
- Do not use other tools, beyond `./scripts/gh.sh` and the comment script (eg. don't use other MCP servers, file edit, etc.)
